---
name: mcp-builder
description: Guide for creating high-quality MCP (Model Context Protocol) servers that enable LLMs to interact with external services through well-designed tools. Use when building MCP servers to integrate external APIs or services, whether in Python (FastMCP) or Node/TypeScript (MCP SDK).
license: Complete terms in LICENSE.txt
---

# MCP Server Development Guide

## Overview

Create MCP (Model Context Protocol) servers that enable LLMs to interact with external services through well-designed tools. The quality of an MCP server is measured by how well it enables LLMs to accomplish real-world tasks.

---

# Process

## 🚀 High-Level Workflow

Creating a high-quality MCP server involves four main phases:

### Phase 1: Deep Research and Planning

#### 1.1 Understand Modern MCP Design

**API Coverage vs. Workflow Tools:**
Balance comprehensive API endpoint coverage with specialized workflow tools. Workflow tools can be more convenient for specific tasks, while comprehensive coverage gives agents flexibility to compose operations. Performance varies by client—some clients benefit from code execution that combines basic tools, while others work better with higher-level workflows. When uncertain, prioritize comprehensive API coverage.

**Tool Naming and Discoverability:**
Clear, descriptive tool names help agents find the right tools quickly. Use consistent prefixes (e.g., `github_create_issue`, `github_list_repos`) and action-oriented naming.

**Context Management:**
Agents benefit from concise tool descriptions and the ability to filter/paginate results. Design tools that return focused, relevant data. Some clients support code execution which can help agents filter and process data efficiently.

**Actionable Error Messages:**
Error messages should guide agents toward solutions with specific suggestions and next steps.

#### 1.2 Study MCP Protocol Documentation

**Navigate the MCP specification:**

Start with the sitemap to find relevant pages: `https://modelcontextprotocol.io/sitemap.xml`

Then fetch specific pages with `.md` suffix for markdown format (e.g., `https://modelcontextprotocol.io/specification/draft.md`).

Key pages to review:
- Specification overview and architecture
- Transport mechanisms (streamable HTTP, stdio)
- Tool, resource, and prompt definitions

#### 1.3 Study Framework Documentation

**Recommended stack:**
- **Language**: TypeScript (high-quality SDK support and good compatibility in many execution environments e.g. MCPB. Plus AI models are good at generating TypeScript code, benefiting from its broad usage, static typing and good linting tools)
- **Transport**: Streamable HTTP for remote servers, using stateless JSON (simpler to scale and maintain, as opposed to stateful sessions and streaming responses). stdio for local servers.

**Load framework documentation:**

- **MCP Best Practices**: [📋 View Best Practices](./reference/mcp_best_practices.md) - Core guidelines

**For TypeScript (recommended):**

The TypeScript SDK has two major versions. Pick one before writing code:
- **v2** (`@modelcontextprotocol/server`): the current stable release. Use it for new servers.
- **v1** (`@modelcontextprotocol/sdk`): receives bug and security fixes only. Use it only when the project's `package.json` already depends on `@modelcontextprotocol/sdk`, or migrate that project with `npx @modelcontextprotocol/codemod@latest v1-to-v2 .`

If the project already uses v1, tell the user once, in a sentence or two, that v2 (`@modelcontextprotocol/server`) is the current stable release, that v1 receives only bug and security fixes, and that `npx @modelcontextprotocol/codemod@latest v1-to-v2 .` migrates the project. Then continue with v1 unless the user asks to migrate.

Don't mix the two in one project: v1 code samples (imports from `@modelcontextprotocol/sdk/...`) don't apply to v2.

- **TypeScript SDK (v2)**: Use WebFetch to load `https://raw.githubusercontent.com/modelcontextprotocol/typescript-sdk/main/README.md`; the full docs index is `https://ts.sdk.modelcontextprotocol.io/v2/llms.txt`
- [⚡ TypeScript Guide (v2)](./reference/node_mcp_server_v2.md) - TypeScript patterns and examples
- For v1 projects only: `https://raw.githubusercontent.com/modelcontextprotocol/typescript-sdk/v1.x/README.md` and the [TypeScript Guide (v1)](./reference/node_mcp_server.md)

**For Python:**
- **Python SDK**: Use WebFetch to load `https://raw.githubusercontent.com/modelcontextprotocol/python-sdk/main/README.md`
- [🐍 Python Guide](./reference/python_mcp_server.md) - Python patterns and examples

#### 1.4 Plan Your Implementation

**Understand the API:**
Review the service's API documentation to identify key endpoints, authentication requirements, and data models. Use web search and WebFetch as needed.

**Tool Selection:**
Prioritize comprehensive API coverage. List endpoints to implement, starting with the most common operations.

---

### Phase 2: Implementation

#### 2.1 Set Up Project Structure

See language-specific guides for project setup:
- [⚡ TypeScript Guide (v2)](./reference/node_mcp_server_v2.md) - Project structure, package.json, tsconfig.json ([v1](./reference/node_mcp_server.md) for existing v1 projects)
- [🐍 Python Guide](./reference/python_mcp_server.md) - Module organization, dependencies

#### 2.2 Implement Core Infrastructure

Create shared utilities:
- API client with authentication
- Error handling helpers
- Response formatting (JSON/Markdown)
- Pagination support

#### 2.3 Implement Tools

For each tool:

**Input Schema:**
- Use Zod (TypeScript) or Pydantic (Python)
- Include constraints and clear descriptions
- Add examples in field descriptions

**Output Schema:**
- Define `outputSchema` where possible for structured data
- Use `structuredContent` in tool responses (TypeScript SDK feature)
- Helps clients understand and process tool outputs

**Tool Description:**
- Concise summary of functionality
- Parameter descriptions
- Return type schema

**Implementation:**
- Async/await for I/O operations
- Proper error handling with actionable messages
- Support pagination where applicable
- Return both text content and structured data when using modern SDKs

**Annotations:**
- `readOnlyHint`: true/false
- `destructiveHint`: true/false
- `idempotentHint`: true/false
- `openWorldHint`: true/false

---

### Phase 3: Review and Test

#### 3.1 Code Quality

Review for:
- No duplicated code (DRY principle)
- Consistent error handling
- Full type coverage
- Clear tool descriptions

#### 3.2 Build and Test

**TypeScript:**
- Run `npm run build` to verify compilation
- v2 projects: run the self-check script from the [v2 guide](./reference/node_mcp_server_v2.md#verify-your-server) against the built server
- Test with MCP Inspector: `npx @modelcontextprotocol/inspector`

**Python:**
- Verify syntax: `python -m py_compile your_server.py`
- Test with MCP Inspector

See language-specific guides for detailed testing approaches and quality checklists.

---

### Phase 4: Create Evaluations

After implementing your MCP server, create comprehensive evaluations to test its effectiveness.

**Load [✅ Evaluation Guide](./reference/evaluation.md) for complete evaluation guidelines.**

#### 4.1 Understand Evaluation Purpose

Use evaluations to test whether LLMs can effectively use your MCP server to answer realistic, complex questions.

#### 4.2 Create 10 Evaluation Questions

To create effective evaluations, follow the process outlined in the evaluation guide:

1. **Tool Inspection**: List available tools and understand their capabilities
2. **Content Exploration**: Use READ-ONLY operations to explore available data
3. **Question Generation**: Create 10 complex, realistic questions
4. **Answer Verification**: Solve each question yourself to verify answers

#### 4.3 Evaluation Requirements

Ensure each question is:
- **Independent**: Not dependent on other questions
- **Read-only**: Only non-destructive operations required
- **Complex**: Requiring multiple tool calls and deep exploration
- **Realistic**: Based on real use cases humans would care about
- **Verifiable**: Single, clear answer that can be verified by string comparison
- **Stable**: Answer won't change over time

#### 4.4 Output Format

Create an XML file with this structure:

```xml
<evaluation>
  <qa_pair>
    <question>Find discussions about AI model launches with animal codenames. One model needed a specific safety designation that uses the format ASL-X. What number X was being determined for the model named after a spotted wild cat?</question>
    <answer>3</answer>
  </qa_pair>
<!-- More qa_pairs... -->
</evaluation>
```

---

# Reference Files

## 📚 Documentation Library

Load these resources as needed during development:

### Core MCP Documentation (Load First)
- **MCP Protocol**: Start with sitemap at `https://modelcontextprotocol.io/sitemap.xml`, then fetch specific pages with `.md` suffix
- [📋 MCP Best Practices](./reference/mcp_best_practices.md) - Universal MCP guidelines including:
  - Server and tool naming conventions
  - Response format guidelines (JSON vs Markdown)
  - Pagination best practices
  - Transport selection (streamable HTTP vs stdio)
  - Security and error handling standards

### SDK Documentation (Load During Phase 1/2)
- **Python SDK**: Fetch from `https://raw.githubusercontent.com/modelcontextprotocol/python-sdk/main/README.md`
- **TypeScript SDK (v2)**: Fetch from `https://raw.githubusercontent.com/modelcontextprotocol/typescript-sdk/main/README.md`; full docs index at `https://ts.sdk.modelcontextprotocol.io/v2/llms.txt`
- **TypeScript SDK (v1, existing v1 projects only)**: Fetch from `https://raw.githubusercontent.com/modelcontextprotocol/typescript-sdk/v1.x/README.md`

### Language-Specific Implementation Guides (Load During Phase 2)
- [🐍 Python Implementation Guide](./reference/python_mcp_server.md) - Complete Python/FastMCP guide with:
  - Server initialization patterns
  - Pydantic model examples
  - Tool registration with `@mcp.tool`
  - Complete working examples
  - Quality checklist

- [⚡ TypeScript Implementation Guide (SDK v2)](./reference/node_mcp_server_v2.md) - Complete TypeScript guide for `@modelcontextprotocol/server` with:
  - Project setup and the server factory
  - Tool design: Zod 4 schemas, output formats, pagination, errors
  - A complete example serving stdio and Streamable HTTP, plus bearer auth
  - Resources, prompts, and notifications
  - A self-check script to verify the built server
  - Links to SDK examples for advanced features
  - A v1 → v2 translation table, migration steps, and a quality checklist

- [⚡ TypeScript Implementation Guide (SDK v1)](./reference/node_mcp_server.md) - The equivalent guide for existing `@modelcontextprotocol/sdk` projects

### Evaluation Guide (Load During Phase 4)
- [✅ Evaluation Guide](./reference/evaluation.md) - Complete evaluation creation guide with:
  - Question creation guidelines
  - Answer verification strategies
  - XML format specifications
  - Example questions and answers
  - Running an evaluation with the provided scripts
