# Node/TypeScript MCP Server Implementation Guide

> **This guide covers v1 of the TypeScript SDK (`@modelcontextprotocol/sdk`).** Use it only for projects that already depend on v1. For new servers, use the [v2 guide](./node_mcp_server_v2.md).

## Overview

This document provides Node/TypeScript-specific best practices and examples for implementing MCP servers using the MCP TypeScript SDK. It covers project structure, server setup, tool registration patterns, input validation with Zod, error handling, and complete working examples.

---

## Quick Reference

### Key Imports
```typescript
import { McpServer } from "@modelcontextprotocol/sdk/server/mcp.js";
import { StreamableHTTPServerTransport } from "@modelcontextprotocol/sdk/server/streamableHttp.js";
import { StdioServerTransport } from "@modelcontextprotocol/sdk/server/stdio.js";
import express from "express";
import { z } from "zod";
```

### Server Initialization
```typescript
const server = new McpServer({
  name: "service-mcp-server",
  version: "1.0.0"
});
```

### Tool Registration Pattern
```typescript
server.registerTool(
  "tool_name",
  {
    title: "Tool Display Name",
    description: "What the tool does",
    inputSchema: { param: z.string() },
    outputSchema: { result: z.string() }
  },
  async ({ param }) => {
    const output = { result: `Processed: ${param}` };
    return {
      content: [{ type: "text", text: JSON.stringify(output) }],
      structuredContent: output // Modern pattern for structured data
    };
  }
);
```

---

## MCP TypeScript SDK

The official MCP TypeScript SDK provides:
- `McpServer` class for server initialization
- `registerTool` method for tool registration
- Zod schema integration for runtime input validation
- Type-safe tool handler implementations

**IMPORTANT - Use Modern APIs Only:**
- **DO use**: `server.registerTool()`, `server.registerResource()`, `server.registerPrompt()`
- **DO NOT use**: Old deprecated APIs such as `server.tool()`, `server.setRequestHandler(ListToolsRequestSchema, ...)`, or manual handler registration
- The `register*` methods provide better type safety, automatic schema handling, and are the recommended approach

See the MCP SDK documentation in the references for complete details.

## Server Naming Convention

Node/TypeScript MCP servers must follow this naming pattern:
- **Format**: `{service}-mcp-server` (lowercase with hyphens)
- **Examples**: `github-mcp-server`, `jira-mcp-server`, `stripe-mcp-server`

The name should be:
- General (not tied to specific features)
- Descriptive of the service/API being integrated
- Easy to infer from the task description
- Without version numbers or dates

## Project Structure

Create the following structure for Node/TypeScript MCP servers:

```
{service}-mcp-server/
├── package.json
├── tsconfig.json
├── README.md
├── src/
│   ├── index.ts          # Main entry point with McpServer initialization
│   ├── types.ts          # TypeScript type definitions and interfaces
│   ├── tools/            # Tool implementations (one file per domain)
│   ├── services/         # API clients and shared utilities
│   ├── schemas/          # Zod validation schemas
│   └── constants.ts      # Shared constants (API_URL, CHARACTER_LIMIT, etc.)
└── dist/                 # Built JavaScript files (entry point: dist/index.js)
```

## Tool Implementation

### Tool Naming

Use snake_case for tool names (e.g., "search_users", "create_project", "get_channel_info") with clear, action-oriented names.

**Avoid Naming Conflicts**: Include the service context to prevent overlaps:
- Use "slack_send_message" instead of just "send_message"
- Use "github_create_issue" instead of just "create_issue"
- Use "asana_list_tasks" instead of just "list_tasks"

### Tool Structure

Tools are registered using the `registerTool` method with the following requirements:
- Use Zod schemas for runtime input validation and type safety
- The `description` field must be explicitly provided - JSDoc comments are NOT automatically extracted
- Explicitly provide `title`, `description`, `inputSchema`, and `annotations`
- The `inputSchema` must be a Zod schema object (not a JSON schema)
- Type all parameters and return values explicitly

```typescript
import { McpServer } from "@modelcontextprotocol/sdk/server/mcp.js";
import { z } from "zod";

const server = new McpServer({
  name: "example-mcp",
  version: "1.0.0"
});

// Zod schema for input validation
const UserSearchInputSchema = z.object({
  query: z.string()
    .min(2, "Query must be at least 2 characters")
    .max(200, "Query must not exceed 200 characters")
    .describe("Search string to match against names/emails"),
  limit: z.number()
    .int()
    .min(1)
    .max(100)
    .default(20)
    .describe("Maximum results to return"),
  offset: z.number()
    .int()
    .min(0)
    .default(0)
    .describe("Number of results to skip for pagination"),
  response_format: z.nativeEnum(ResponseFormat)
    .default(ResponseFormat.MARKDOWN)
    .describe("Output format: 'markdown' for human-readable or 'json' for machine-readable")
}).strict();

// Type definition from Zod schema
type UserSearchInput = z.infer<typeof UserSearchInputSchema>;

server.registerTool(
  "example_search_users",
  {
    title: "Search Example Users",
    description: `Search for users in the Example system by name, email, or team.

This tool searches across all user profiles in the Example platform, supporting partial matches and various search filters. It does NOT create or modify users, only searches existing ones.

Args:
  - query (string): Search string to match against names/emails
  - limit (number): Maximum results to return, between 1-100 (default: 20)
  - offset (number): Number of results to skip for pagination (default: 0)
  - response_format ('markdown' | 'json'): Output format (default: 'markdown')

Returns:
  For JSON format: Structured data with schema:
  {
    "total": number,           // Total number of matches found
    "count": number,           // Number of results in this response
    "offset": number,          // Current pagination offset
    "users": [
      {
        "id": string,          // User ID (e.g., "U123456789")
        "name": string,        // Full name (e.g., "John Doe")
        "email": string,       // Email address
        "team": string,        // Team name (optional)
        "active": boolean      // Whether user is active
      }
    ],
    "has_more": boolean,       // Whether more results are available
    "next_offset": number      // Offset for next page (if has_more is true)
  }

Examples:
  - Use when: "Find all marketing team members" -> params with query="team:marketing"
  - Use when: "Search for John's account" -> params with query="john"
  - Don't use when: You need to create a user (use example_create_user instead)

Error Handling:
  - Returns "Error: Rate limit exceeded" if too many requests (429 status)
  - Returns "No users found matching '<query>'" if search returns empty`,
    inputSchema: UserSearchInputSchema,
    annotations: {
      readOnlyHint: true,
      destructiveHint: false,
      idempotentHint: true,
      openWorldHint: true
    }
  },
  async (params: UserSearchInput) => {
    try {
      // Input validation is handled by Zod schema
      // Make API request using validated parameters
      const data = await makeApiRequest<any>(
        "users/search",
        "GET",
        undefined,
        {
          q: params.query,
          limit: params.limit,
          offset: params.offset
        }
      );

      const users = data.users || [];
      const total = data.total || 0;

      if (!users.length) {
        return {
          content: [{
            type: "text",
            text: `No users found matching '${params.query}'`
          }]
        };
      }

      // Prepare structured output
      const output = {
        total,
        count: users.length,
        offset: params.offset,
        users: users.map((user: any) => ({
          id: user.id,
          name: user.name,
          email: user.email,
          ...(user.team ? { team: user.team } : {}),
          active: user.active ?? true
        })),
        has_more: total > params.offset + users.length,
        ...(total > params.offset + users.length ? {
          next_offset: params.offset + users.length
        } : {})
      };

      // Format text representation based on requested format
      let textContent: string;
      if (params.response_format === ResponseFormat.MARKDOWN) {
        const lines = [`# User Search Results: '${params.query}'`, "",
          `Found ${total} users (showing ${users.length})`, ""];
        for (const user of users) {
          lines.push(`## ${user.name} (${user.id})`);
          lines.push(`- **Email**: ${user.email}`);
          if (user.team) lines.push(`- **Team**: ${user.team}`);
          lines.push("");
        }
        textContent = lines.join("\n");
      } else {
        textContent = JSON.stringify(output, null, 2);
      }

      return {
        content: [{ type: "text", text: textContent }],
        structuredContent: output // Modern pattern for structured data
      };
    } catch (error) {
      return {
        content: [{
          type: "text",
          text: handleApiError(error)
        }]
      };
    }
  }
);
```

## Zod Schemas for Input Validation

Zod provides runtime type validation:

```typescript
import { z } from "zod";

// Basic schema with validation
const CreateUserSchema = z.object({
  name: z.string()
    .min(1, "Name is required")
    .max(100, "Name must not exceed 100 characters"),
  email: z.string()
    .email("Invalid email format"),
  age: z.number()
    .int("Age must be a whole number")
    .min(0, "Age cannot be negative")
    .max(150, "Age cannot be greater than 150")
}).strict();  // Use .strict() to forbid extra fields

// Enums
enum ResponseFormat {
  MARKDOWN = "markdown",
  JSON = "json"
}

const SearchSchema = z.object({
  response_format: z.nativeEnum(ResponseFormat)
    .default(ResponseFormat.MARKDOWN)
    .describe("Output format")
});

// Optional fields with defaults
const PaginationSchema = z.object({
  limit: z.number()
    .int()
    .min(1)
    .max(100)
    .default(20)
    .describe("Maximum results to return"),
  offset: z.number()
    .int()
    .min(0)
    .default(0)
    .describe("Number of results to skip")
});
```

## Response Format Options

Support multiple output formats for flexibility:

```typescript
enum ResponseFormat {
  MARKDOWN = "markdown",
  JSON = "json"
}

const inputSchema = z.object({
  query: z.string(),
  response_format: z.nativeEnum(ResponseFormat)
    .default(ResponseFormat.MARKDOWN)
    .describe("Output format: 'markdown' for human-readable or 'json' for machine-readable")
});
```

**Markdown format**:
- Use headers, lists, and formatting for clarity
- Convert timestamps to human-readable format
- Show display names with IDs in parentheses
- Omit verbose metadata
- Group related information logically

**JSON format**:
- Return complete, structured data suitable for programmatic processing
- Include all available fields and metadata
- Use consistent field names and types

## Pagination Implementation

For tools that list resources:

```typescript
const ListSchema = z.object({
  limit: z.number().int().min(1).max(100).default(20),
  offset: z.number().int().min(0).default(0)
});

async function listItems(params: z.infer<typeof ListSchema>) {
  const data = await apiRequest(params.limit, params.offset);

  const response = {
    total: data.total,
    count: data.items.length,
    offset: params.offset,
    items: data.items,
    has_more: data.total > params.offset + data.items.length,
    next_offset: data.total > params.offset + data.items.length
      ? params.offset + data.items.length
      : undefined
  };

  return JSON.stringify(response, null, 2);
}
```

## Character Limits and Truncation

Add a CHARACTER_LIMIT constant to prevent overwhelming responses:

```typescript
// At module level in constants.ts
export const CHARACTER_LIMIT = 25000;  // Maximum response size in characters

async function searchTool(params: SearchInput) {
  let result = generateResponse(data);

  // Check character limit and truncate if needed
  if (result.length > CHARACTER_LIMIT) {
    const truncatedData = data.slice(0, Math.max(1, data.length / 2));
    response.data = truncatedData;
    response.truncated = true;
    response.truncation_message =
      `Response truncated from ${data.length} to ${truncatedData.length} items. ` +
      `Use 'offset' parameter or add filters to see more results.`;
    result = JSON.stringify(response, null, 2);
  }

  return result;
}
```

## Error Handling

Provide clear, actionable error messages:

```typescript
import axios, { AxiosError } from "axios";

function handleApiError(error: unknown): string {
  if (error instanceof AxiosError) {
    if (error.response) {
      switch (error.response.status) {
        case 404:
          return "Error: Resource not found. Please check the ID is correct.";
        case 403:
          return "Error: Permission denied. You don't have access to this resource.";
        case 429:
          return "Error: Rate limit exceeded. Please wait before making more requests.";
        default:
          return `Error: API request failed with status ${error.response.status}`;
      }
    } else if (error.code === "ECONNABORTED") {
      return "Error: Request timed out. Please try again.";
    }
  }
  return `Error: Unexpected error occurred: ${error instanceof Error ? error.message : String(error)}`;
}
```

## Shared Utilities

Extract common functionality into reusable functions:

```typescript
// Shared API request function
async function makeApiRequest<T>(
  endpoint: string,
  method: "GET" | "POST" | "PUT" | "DELETE" = "GET",
  data?: any,
  params?: any
): Promise<T> {
  try {
    const response = await axios({
      method,
      url: `${API_BASE_URL}/${endpoint}`,
      data,
      params,
      timeout: 30000,
      headers: {
        "Content-Type": "application/json",
        "Accept": "application/json"
      }
    });
    return response.data;
  } catch (error) {
    throw error;
  }
}
```

## Async/Await Best Practices

Always use async/await for network requests and I/O operations:

```typescript
// Good: Async network request
async function fetchData(resourceId: string): Promise<ResourceData> {
  const response = await axios.get(`${API_URL}/resource/${resourceId}`);
  return response.data;
}

// Bad: Promise chains
function fetchData(resourceId: string): Promise<ResourceData> {
  return axios.get(`${API_URL}/resource/${resourceId}`)
    .then(response => response.data);  // Harder to read and maintain
}
```

## TypeScript Best Practices

1. **Use Strict TypeScript**: Enable strict mode in tsconfig.json
2. **Define Interfaces**: Create clear interface definitions for all data structures
3. **Avoid `any`**: Use proper types or `unknown` instead of `any`
4. **Zod for Runtime Validation**: Use Zod schemas to validate external data
5. **Type Guards**: Create type guard functions for complex type checking
6. **Error Handling**: Always use try-catch with proper error type checking
7. **Null Safety**: Use optional chaining (`?.`) and nullish coalescing (`??`)

```typescript
// Good: Type-safe with Zod and interfaces
interface UserResponse {
  id: string;
  name: string;
  email: string;
  team?: string;
  active: boolean;
}

const UserSchema = z.object({
  id: z.string(),
  name: z.string(),
  email: z.string().email(),
  team: z.string().optional(),
  active: z.boolean()
});

type User = z.infer<typeof UserSchema>;

async function getUser(id: string): Promise<User> {
  const data = await apiCall(`/users/${id}`);
  return UserSchema.parse(data);  // Runtime validation
}

// Bad: Using any
async function getUser(id: string): Promise<any> {
  return await apiCall(`/users/${id}`);  // No type safety
}
```

## Package Configuration

### package.json

```json
{
  "name": "{service}-mcp-server",
  "version": "1.0.0",
  "description": "MCP server for {Service} API integration",
  "type": "module",
  "main": "dist/index.js",
  "scripts": {
    "start": "node dist/index.js",
    "dev": "tsx watch src/index.ts",
    "build": "tsc",
    "clean": "rm -rf dist"
  },
  "engines": {
    "node": ">=18"
  },
  "dependencies": {
    "@modelcontextprotocol/sdk": "^1.6.1",
    "axios": "^1.7.9",
    "zod": "^3.23.8"
  },
  "devDependencies": {
    "@types/node": "^22.10.0",
    "tsx": "^4.19.2",
    "typescript": "^5.7.2"
  }
}
```

### tsconfig.json

```json
{
  "compilerOptions": {
    "target": "ES2022",
    "module": "Node16",
    "moduleResolution": "Node16",
    "lib": ["ES2022"],
    "outDir": "./dist",
    "rootDir": "./src",
    "strict": true,
    "esModuleInterop": true,
    "skipLibCheck": true,
    "forceConsistentCasingInFileNames": true,
    "declaration": true,
    "declarationMap": true,
    "sourceMap": true,
    "allowSyntheticDefaultImports": true
  },
  "include": ["src/**/*"],
  "exclude": ["node_modules", "dist"]
}
```

## Complete Example

```typescript
#!/usr/bin/env node
/**
 * MCP Server for Example Service.
 *
 * This server provides tools to interact with Example API, including user search,
 * project management, and data export capabilities.
 */

import { McpServer } from "@modelcontextprotocol/sdk/server/mcp.js";
import { StdioServerTransport } from "@modelcontextprotocol/sdk/server/stdio.js";
import { z } from "zod";
import axios, { AxiosError } from "axios";

// Constants
const API_BASE_URL = "https://api.example.com/v1";
const CHARACTER_LIMIT = 25000;

// Enums
enum ResponseFormat {
  MARKDOWN = "markdown",
  JSON = "json"
}

// Zod schemas
const UserSearchInputSchema = z.object({
  query: z.string()
    .min(2, "Query must be at least 2 characters")
    .max(200, "Query must not exceed 200 characters")
    .describe("Search string to match against names/emails"),
  limit: z.number()
    .int()
    .min(1)
    .max(100)
    .default(20)
    .describe("Maximum results to return"),
  offset: z.number()
    .int()
    .min(0)
    .default(0)
    .describe("Number of results to skip for pagination"),
  response_format: z.nativeEnum(ResponseFormat)
    .default(ResponseFormat.MARKDOWN)
    .describe("Output format: 'markdown' for human-readable or 'json' for machine-readable")
}).strict();

type UserSearchInput = z.infer<typeof UserSearchInputSchema>;

// Shared utility functions
async function makeApiRequest<T>(
  endpoint: string,
  method: "GET" | "POST" | "PUT" | "DELETE" = "GET",
  data?: any,
  params?: any
): Promise<T> {
  try {
    const response = await axios({
      method,
      url: `${API_BASE_URL}/${endpoint}`,
      data,
      params,
      timeout: 30000,
      headers: {
        "Content-Type": "application/json",
        "Accept": "application/json"
      }
    });
    return response.data;
  } catch (error) {
    throw error;
  }
}

function handleApiError(error: unknown): string {
  if (error instanceof AxiosError) {
    if (error.response) {
      switch (error.response.status) {
        case 404:
          return "Error: Resource not found. Please check the ID is correct.";
        case 403:
          return "Error: Permission denied. You don't have access to this resource.";
        case 429:
          return "Error: Rate limit exceeded. Please wait before making more requests.";
        default:
          return `Error: API request failed with status ${error.response.status}`;
      }
    } else if (error.code === "ECONNABORTED") {
      return "Error: Request timed out. Please try again.";
    }
  }
  return `Error: Unexpected error occurred: ${error instanceof Error ? error.message : String(error)}`;
}

// Create MCP server instance
const server = new McpServer({
  name: "example-mcp",
  version: "1.0.0"
});

// Register tools
server.registerTool(
  "example_search_users",
  {
    title: "Search Example Users",
    description: `[Full description as shown above]`,
    inputSchema: UserSearchInputSchema,
    annotations: {
      readOnlyHint: true,
      destructiveHint: false,
      idempotentHint: true,
      openWorldHint: true
    }
  },
  async (params: UserSearchInput) => {
    // Implementation as shown above
  }
);

// Main function
// For stdio (local):
async function runStdio() {
  if (!process.env.EXAMPLE_API_KEY) {
    console.error("ERROR: EXAMPLE_API_KEY environment variable is required");
    process.exit(1);
  }

  const transport = new StdioServerTransport();
  await server.connect(transport);
  console.error("MCP server running via stdio");
}

// For streamable HTTP (remote):
async function runHTTP() {
  if (!process.env.EXAMPLE_API_KEY) {
    console.error("ERROR: EXAMPLE_API_KEY environment variable is required");
    process.exit(1);
  }

  const app = express();
  app.use(express.json());

  app.post('/mcp', async (req, res) => {
    const transport = new StreamableHTTPServerTransport({
      sessionIdGenerator: undefined,
      enableJsonResponse: true
    });
    res.on('close', () => transport.close());
    await server.connect(transport);
    await transport.handleRequest(req, res, req.body);
  });

  const port = parseInt(process.env.PORT || '3000');
  app.listen(port, () => {
    console.error(`MCP server running on http://localhost:${port}/mcp`);
  });
}

// Choose transport based on environment
const transport = process.env.TRANSPORT || 'stdio';
if (transport === 'http') {
  runHTTP().catch(error => {
    console.error("Server error:", error);
    process.exit(1);
  });
} else {
  runStdio().catch(error => {
    console.error("Server error:", error);
    process.exit(1);
  });
}
```

---

## Advanced MCP Features

### Resource Registration

Expose data as resources for efficient, URI-based access:

```typescript
import { ResourceTemplate } from "@modelcontextprotocol/sdk/types.js";

// Register a resource with URI template
server.registerResource(
  {
    uri: "file://documents/{name}",
    name: "Document Resource",
    description: "Access documents by name",
    mimeType: "text/plain"
  },
  async (uri: string) => {
    // Extract parameter from URI
    const match = uri.match(/^file:\/\/documents\/(.+)$/);
    if (!match) {
      throw new Error("Invalid URI format");
    }

    const documentName = match[1];
    const content = await loadDocument(documentName);

    return {
      contents: [{
        uri,
        mimeType: "text/plain",
        text: content
      }]
    };
  }
);

// List available resources dynamically
server.registerResourceList(async () => {
  const documents = await getAvailableDocuments();
  return {
    resources: documents.map(doc => ({
      uri: `file://documents/${doc.name}`,
      name: doc.name,
      mimeType: "text/plain",
      description: doc.description
    }))
  };
});
```

**When to use Resources vs Tools:**
- **Resources**: For data access with simple URI-based parameters
- **Tools**: For complex operations requiring validation and business logic
- **Resources**: When data is relatively static or template-based
- **Tools**: When operations have side effects or complex workflows

### Transport Options

The TypeScript SDK supports two main transport mechanisms:

#### Streamable HTTP (Recommended for Remote Servers)

```typescript
import { StreamableHTTPServerTransport } from "@modelcontextprotocol/sdk/server/streamableHttp.js";
import express from "express";

const app = express();
app.use(express.json());

app.post('/mcp', async (req, res) => {
  // Create new transport for each request (stateless, prevents request ID collisions)
  const transport = new StreamableHTTPServerTransport({
    sessionIdGenerator: undefined,
    enableJsonResponse: true
  });

  res.on('close', () => transport.close());

  await server.connect(transport);
  await transport.handleRequest(req, res, req.body);
});

app.listen(3000);
```

#### stdio (For Local Integrations)

```typescript
import { StdioServerTransport } from "@modelcontextprotocol/sdk/server/stdio.js";

const transport = new StdioServerTransport();
await server.connect(transport);
```

**Transport selection:**
- **Streamable HTTP**: Web services, remote access, multiple clients
- **stdio**: Command-line tools, local development, subprocess integration

### Notification Support

Notify clients when server state changes:

```typescript
// Notify when tools list changes
server.notification({
  method: "notifications/tools/list_changed"
});

// Notify when resources change
server.notification({
  method: "notifications/resources/list_changed"
});
```

Use notifications sparingly - only when server capabilities genuinely change.

---

## Code Best Practices

### Code Composability and Reusability

Your implementation MUST prioritize composability and code reuse:

1. **Extract Common Functionality**:
   - Create reusable helper functions for operations used across multiple tools
   - Build shared API clients for HTTP requests instead of duplicating code
   - Centralize error handling logic in utility functions
   - Extract business logic into dedicated functions that can be composed
   - Extract shared markdown or JSON field selection & formatting functionality

2. **Avoid Duplication**:
   - NEVER copy-paste similar code between tools
   - If you find yourself writing similar logic twice, extract it into a function
   - Common operations like pagination, filtering, field selection, and formatting should be shared
   - Authentication/authorization logic should be centralized

## Building and Running

Always build your TypeScript code before running:

```bash
# Build the project
npm run build

# Run the server
npm start

# Development with auto-reload
npm run dev
```

Always ensure `npm run build` completes successfully before considering the implementation complete.

## Quality Checklist

Before finalizing your Node/TypeScript MCP server implementation, ensure:

### Strategic Design
- [ ] Tools enable complete workflows, not just API endpoint wrappers
- [ ] Tool names reflect natural task subdivisions
- [ ] Response formats optimize for agent context efficiency
- [ ] Human-readable identifiers used where appropriate
- [ ] Error messages guide agents toward correct usage

### Implementation Quality
- [ ] FOCUSED IMPLEMENTATION: Most important and valuable tools implemented
- [ ] All tools registered using `registerTool` with complete configuration
- [ ] All tools include `title`, `description`, `inputSchema`, and `annotations`
- [ ] Annotations correctly set (readOnlyHint, destructiveHint, idempotentHint, openWorldHint)
- [ ] All tools use Zod schemas for runtime input validation with `.strict()` enforcement
- [ ] All Zod schemas have proper constraints and descriptive error messages
- [ ] All tools have comprehensive descriptions with explicit input/output types
- [ ] Descriptions include return value examples and complete schema documentation
- [ ] Error messages are clear, actionable, and educational

### TypeScript Quality
- [ ] TypeScript interfaces are defined for all data structures
- [ ] Strict TypeScript is enabled in tsconfig.json
- [ ] No use of `any` type - use `unknown` or proper types instead
- [ ] All async functions have explicit Promise<T> return types
- [ ] Error handling uses proper type guards (e.g., `axios.isAxiosError`, `z.ZodError`)

### Advanced Features (where applicable)
- [ ] Resources registered for appropriate data endpoints
- [ ] Appropriate transport configured (stdio or streamable HTTP)
- [ ] Notifications implemented for dynamic server capabilities
- [ ] Type-safe with SDK interfaces

### Project Configuration
- [ ] Package.json includes all necessary dependencies
- [ ] Build script produces working JavaScript in dist/ directory
- [ ] Main entry point is properly configured as dist/index.js
- [ ] Server name follows format: `{service}-mcp-server`
- [ ] tsconfig.json properly configured with strict mode

### Code Quality
- [ ] Pagination is properly implemented where applicable
- [ ] Large responses check CHARACTER_LIMIT constant and truncate with clear messages
- [ ] Filtering options are provided for potentially large result sets
- [ ] All network operations handle timeouts and connection errors gracefully
- [ ] Common functionality is extracted into reusable functions
- [ ] Return types are consistent across similar operations

### Testing and Build
- [ ] `npm run build` completes successfully without errors
- [ ] dist/index.js created and executable
- [ ] Server runs: `node dist/index.js --help`
- [ ] All imports resolve correctly
- [ ] Sample tool calls work as expected