# Python MCP Server Implementation Guide

## Overview

This document provides Python-specific best practices and examples for implementing MCP servers using the MCP Python SDK. It covers server setup, tool registration patterns, input validation with Pydantic, error handling, and complete working examples.

---

## Quick Reference

### Key Imports
```python
from mcp.server.fastmcp import FastMCP
from pydantic import BaseModel, Field, field_validator, ConfigDict
from typing import Optional, List, Dict, Any
from enum import Enum
import httpx
```

### Server Initialization
```python
mcp = FastMCP("service_mcp")
```

### Tool Registration Pattern
```python
@mcp.tool(name="tool_name", annotations={...})
async def tool_function(params: InputModel) -> str:
    # Implementation
    pass
```

---

## MCP Python SDK and FastMCP

The official MCP Python SDK provides FastMCP, a high-level framework for building MCP servers. It provides:
- Automatic description and inputSchema generation from function signatures and docstrings
- Pydantic model integration for input validation
- Decorator-based tool registration with `@mcp.tool`

**For complete SDK documentation, use WebFetch to load:**
`https://raw.githubusercontent.com/modelcontextprotocol/python-sdk/main/README.md`

## Server Naming Convention

Python MCP servers must follow this naming pattern:
- **Format**: `{service}_mcp` (lowercase with underscores)
- **Examples**: `github_mcp`, `jira_mcp`, `stripe_mcp`

The name should be:
- General (not tied to specific features)
- Descriptive of the service/API being integrated
- Easy to infer from the task description
- Without version numbers or dates

## Tool Implementation

### Tool Naming

Use snake_case for tool names (e.g., "search_users", "create_project", "get_channel_info") with clear, action-oriented names.

**Avoid Naming Conflicts**: Include the service context to prevent overlaps:
- Use "slack_send_message" instead of just "send_message"
- Use "github_create_issue" instead of just "create_issue"
- Use "asana_list_tasks" instead of just "list_tasks"

### Tool Structure with FastMCP

Tools are defined using the `@mcp.tool` decorator with Pydantic models for input validation:

```python
from pydantic import BaseModel, Field, ConfigDict
from mcp.server.fastmcp import FastMCP

# Initialize the MCP server
mcp = FastMCP("example_mcp")

# Define Pydantic model for input validation
class ServiceToolInput(BaseModel):
    '''Input model for service tool operation.'''
    model_config = ConfigDict(
        str_strip_whitespace=True,  # Auto-strip whitespace from strings
        validate_assignment=True,    # Validate on assignment
        extra='forbid'              # Forbid extra fields
    )

    param1: str = Field(..., description="First parameter description (e.g., 'user123', 'project-abc')", min_length=1, max_length=100)
    param2: Optional[int] = Field(default=None, description="Optional integer parameter with constraints", ge=0, le=1000)
    tags: Optional[List[str]] = Field(default_factory=list, description="List of tags to apply", max_items=10)

@mcp.tool(
    name="service_tool_name",
    annotations={
        "title": "Human-Readable Tool Title",
        "readOnlyHint": True,     # Tool does not modify environment
        "destructiveHint": False,  # Tool does not perform destructive operations
        "idempotentHint": True,    # Repeated calls have no additional effect
        "openWorldHint": False     # Tool does not interact with external entities
    }
)
async def service_tool_name(params: ServiceToolInput) -> str:
    '''Tool description automatically becomes the 'description' field.

    This tool performs a specific operation on the service. It validates all inputs
    using the ServiceToolInput Pydantic model before processing.

    Args:
        params (ServiceToolInput): Validated input parameters containing:
            - param1 (str): First parameter description
            - param2 (Optional[int]): Optional parameter with default
            - tags (Optional[List[str]]): List of tags

    Returns:
        str: JSON-formatted response containing operation results
    '''
    # Implementation here
    pass
```

## Pydantic v2 Key Features

- Use `model_config` instead of nested `Config` class
- Use `field_validator` instead of deprecated `validator`
- Use `model_dump()` instead of deprecated `dict()`
- Validators require `@classmethod` decorator
- Type hints are required for validator methods

```python
from pydantic import BaseModel, Field, field_validator, ConfigDict

class CreateUserInput(BaseModel):
    model_config = ConfigDict(
        str_strip_whitespace=True,
        validate_assignment=True
    )

    name: str = Field(..., description="User's full name", min_length=1, max_length=100)
    email: str = Field(..., description="User's email address", pattern=r'^[\w\.-]+@[\w\.-]+\.\w+$')
    age: int = Field(..., description="User's age", ge=0, le=150)

    @field_validator('email')
    @classmethod
    def validate_email(cls, v: str) -> str:
        if not v.strip():
            raise ValueError("Email cannot be empty")
        return v.lower()
```

## Response Format Options

Support multiple output formats for flexibility:

```python
from enum import Enum

class ResponseFormat(str, Enum):
    '''Output format for tool responses.'''
    MARKDOWN = "markdown"
    JSON = "json"

class UserSearchInput(BaseModel):
    query: str = Field(..., description="Search query")
    response_format: ResponseFormat = Field(
        default=ResponseFormat.MARKDOWN,
        description="Output format: 'markdown' for human-readable or 'json' for machine-readable"
    )
```

**Markdown format**:
- Use headers, lists, and formatting for clarity
- Convert timestamps to human-readable format (e.g., "2024-01-15 10:30:00 UTC" instead of epoch)
- Show display names with IDs in parentheses (e.g., "@john.doe (U123456)")
- Omit verbose metadata (e.g., show only one profile image URL, not all sizes)
- Group related information logically

**JSON format**:
- Return complete, structured data suitable for programmatic processing
- Include all available fields and metadata
- Use consistent field names and types

## Pagination Implementation

For tools that list resources:

```python
class ListInput(BaseModel):
    limit: Optional[int] = Field(default=20, description="Maximum results to return", ge=1, le=100)
    offset: Optional[int] = Field(default=0, description="Number of results to skip for pagination", ge=0)

async def list_items(params: ListInput) -> str:
    # Make API request with pagination
    data = await api_request(limit=params.limit, offset=params.offset)

    # Return pagination info
    response = {
        "total": data["total"],
        "count": len(data["items"]),
        "offset": params.offset,
        "items": data["items"],
        "has_more": data["total"] > params.offset + len(data["items"]),
        "next_offset": params.offset + len(data["items"]) if data["total"] > params.offset + len(data["items"]) else None
    }
    return json.dumps(response, indent=2)
```

## Error Handling

Provide clear, actionable error messages:

```python
def _handle_api_error(e: Exception) -> str:
    '''Consistent error formatting across all tools.'''
    if isinstance(e, httpx.HTTPStatusError):
        if e.response.status_code == 404:
            return "Error: Resource not found. Please check the ID is correct."
        elif e.response.status_code == 403:
            return "Error: Permission denied. You don't have access to this resource."
        elif e.response.status_code == 429:
            return "Error: Rate limit exceeded. Please wait before making more requests."
        return f"Error: API request failed with status {e.response.status_code}"
    elif isinstance(e, httpx.TimeoutException):
        return "Error: Request timed out. Please try again."
    return f"Error: Unexpected error occurred: {type(e).__name__}"
```

## Shared Utilities

Extract common functionality into reusable functions:

```python
# Shared API request function
async def _make_api_request(endpoint: str, method: str = "GET", **kwargs) -> dict:
    '''Reusable function for all API calls.'''
    async with httpx.AsyncClient() as client:
        response = await client.request(
            method,
            f"{API_BASE_URL}/{endpoint}",
            timeout=30.0,
            **kwargs
        )
        response.raise_for_status()
        return response.json()
```

## Async/Await Best Practices

Always use async/await for network requests and I/O operations:

```python
# Good: Async network request
async def fetch_data(resource_id: str) -> dict:
    async with httpx.AsyncClient() as client:
        response = await client.get(f"{API_URL}/resource/{resource_id}")
        response.raise_for_status()
        return response.json()

# Bad: Synchronous request
def fetch_data(resource_id: str) -> dict:
    response = requests.get(f"{API_URL}/resource/{resource_id}")  # Blocks
    return response.json()
```

## Type Hints

Use type hints throughout:

```python
from typing import Optional, List, Dict, Any

async def get_user(user_id: str) -> Dict[str, Any]:
    data = await fetch_user(user_id)
    return {"id": data["id"], "name": data["name"]}
```

## Tool Docstrings

Every tool must have comprehensive docstrings with explicit type information:

```python
async def search_users(params: UserSearchInput) -> str:
    '''
    Search for users in the Example system by name, email, or team.

    This tool searches across all user profiles in the Example platform,
    supporting partial matches and various search filters. It does NOT
    create or modify users, only searches existing ones.

    Args:
        params (UserSearchInput): Validated input parameters containing:
            - query (str): Search string to match against names/emails (e.g., "john", "@example.com", "team:marketing")
            - limit (Optional[int]): Maximum results to return, between 1-100 (default: 20)
            - offset (Optional[int]): Number of results to skip for pagination (default: 0)

    Returns:
        str: JSON-formatted string containing search results with the following schema:

        Success response:
        {
            "total": int,           # Total number of matches found
            "count": int,           # Number of results in this response
            "offset": int,          # Current pagination offset
            "users": [
                {
                    "id": str,      # User ID (e.g., "U123456789")
                    "name": str,    # Full name (e.g., "John Doe")
                    "email": str,   # Email address (e.g., "john@example.com")
                    "team": str     # Team name (e.g., "Marketing") - optional
                }
            ]
        }

        Error response:
        "Error: <error message>" or "No users found matching '<query>'"

    Examples:
        - Use when: "Find all marketing team members" -> params with query="team:marketing"
        - Use when: "Search for John's account" -> params with query="john"
        - Don't use when: You need to create a user (use example_create_user instead)
        - Don't use when: You have a user ID and need full details (use example_get_user instead)

    Error Handling:
        - Input validation errors are handled by Pydantic model
        - Returns "Error: Rate limit exceeded" if too many requests (429 status)
        - Returns "Error: Invalid API authentication" if API key is invalid (401 status)
        - Returns formatted list of results or "No users found matching 'query'"
    '''
```

## Complete Example

See below for a complete Python MCP server example:

```python
#!/usr/bin/env python3
'''
MCP Server for Example Service.

This server provides tools to interact with Example API, including user search,
project management, and data export capabilities.
'''

from typing import Optional, List, Dict, Any
from enum import Enum
import httpx
from pydantic import BaseModel, Field, field_validator, ConfigDict
from mcp.server.fastmcp import FastMCP

# Initialize the MCP server
mcp = FastMCP("example_mcp")

# Constants
API_BASE_URL = "https://api.example.com/v1"

# Enums
class ResponseFormat(str, Enum):
    '''Output format for tool responses.'''
    MARKDOWN = "markdown"
    JSON = "json"

# Pydantic Models for Input Validation
class UserSearchInput(BaseModel):
    '''Input model for user search operations.'''
    model_config = ConfigDict(
        str_strip_whitespace=True,
        validate_assignment=True
    )

    query: str = Field(..., description="Search string to match against names/emails", min_length=2, max_length=200)
    limit: Optional[int] = Field(default=20, description="Maximum results to return", ge=1, le=100)
    offset: Optional[int] = Field(default=0, description="Number of results to skip for pagination", ge=0)
    response_format: ResponseFormat = Field(default=ResponseFormat.MARKDOWN, description="Output format")

    @field_validator('query')
    @classmethod
    def validate_query(cls, v: str) -> str:
        if not v.strip():
            raise ValueError("Query cannot be empty or whitespace only")
        return v.strip()

# Shared utility functions
async def _make_api_request(endpoint: str, method: str = "GET", **kwargs) -> dict:
    '''Reusable function for all API calls.'''
    async with httpx.AsyncClient() as client:
        response = await client.request(
            method,
            f"{API_BASE_URL}/{endpoint}",
            timeout=30.0,
            **kwargs
        )
        response.raise_for_status()
        return response.json()

def _handle_api_error(e: Exception) -> str:
    '''Consistent error formatting across all tools.'''
    if isinstance(e, httpx.HTTPStatusError):
        if e.response.status_code == 404:
            return "Error: Resource not found. Please check the ID is correct."
        elif e.response.status_code == 403:
            return "Error: Permission denied. You don't have access to this resource."
        elif e.response.status_code == 429:
            return "Error: Rate limit exceeded. Please wait before making more requests."
        return f"Error: API request failed with status {e.response.status_code}"
    elif isinstance(e, httpx.TimeoutException):
        return "Error: Request timed out. Please try again."
    return f"Error: Unexpected error occurred: {type(e).__name__}"

# Tool definitions
@mcp.tool(
    name="example_search_users",
    annotations={
        "title": "Search Example Users",
        "readOnlyHint": True,
        "destructiveHint": False,
        "idempotentHint": True,
        "openWorldHint": True
    }
)
async def example_search_users(params: UserSearchInput) -> str:
    '''Search for users in the Example system by name, email, or team.

    [Full docstring as shown above]
    '''
    try:
        # Make API request using validated parameters
        data = await _make_api_request(
            "users/search",
            params={
                "q": params.query,
                "limit": params.limit,
                "offset": params.offset
            }
        )

        users = data.get("users", [])
        total = data.get("total", 0)

        if not users:
            return f"No users found matching '{params.query}'"

        # Format response based on requested format
        if params.response_format == ResponseFormat.MARKDOWN:
            lines = [f"# User Search Results: '{params.query}'", ""]
            lines.append(f"Found {total} users (showing {len(users)})")
            lines.append("")

            for user in users:
                lines.append(f"## {user['name']} ({user['id']})")
                lines.append(f"- **Email**: {user['email']}")
                if user.get('team'):
                    lines.append(f"- **Team**: {user['team']}")
                lines.append("")

            return "\n".join(lines)

        else:
            # Machine-readable JSON format
            import json
            response = {
                "total": total,
                "count": len(users),
                "offset": params.offset,
                "users": users
            }
            return json.dumps(response, indent=2)

    except Exception as e:
        return _handle_api_error(e)

if __name__ == "__main__":
    mcp.run()
```

---

## Advanced FastMCP Features

### Context Parameter Injection

FastMCP can automatically inject a `Context` parameter into tools for advanced capabilities like logging, progress reporting, resource reading, and user interaction:

```python
from mcp.server.fastmcp import FastMCP, Context

mcp = FastMCP("example_mcp")

@mcp.tool()
async def advanced_search(query: str, ctx: Context) -> str:
    '''Advanced tool with context access for logging and progress.'''

    # Report progress for long operations
    await ctx.report_progress(0.25, "Starting search...")

    # Log information for debugging
    await ctx.log_info("Processing query", {"query": query, "timestamp": datetime.now()})

    # Perform search
    results = await search_api(query)
    await ctx.report_progress(0.75, "Formatting results...")

    # Access server configuration
    server_name = ctx.fastmcp.name

    return format_results(results)

@mcp.tool()
async def interactive_tool(resource_id: str, ctx: Context) -> str:
    '''Tool that can request additional input from users.'''

    # Request sensitive information when needed
    api_key = await ctx.elicit(
        prompt="Please provide your API key:",
        input_type="password"
    )

    # Use the provided key
    return await api_call(resource_id, api_key)
```

**Context capabilities:**
- `ctx.report_progress(progress, message)` - Report progress for long operations
- `ctx.log_info(message, data)` / `ctx.log_error()` / `ctx.log_debug()` - Logging
- `ctx.elicit(prompt, input_type)` - Request input from users
- `ctx.fastmcp.name` - Access server configuration
- `ctx.read_resource(uri)` - Read MCP resources

### Resource Registration

Expose data as resources for efficient, template-based access:

```python
@mcp.resource("file://documents/{name}")
async def get_document(name: str) -> str:
    '''Expose documents as MCP resources.

    Resources are useful for static or semi-static data that doesn't
    require complex parameters. They use URI templates for flexible access.
    '''
    document_path = f"./docs/{name}"
    with open(document_path, "r") as f:
        return f.read()

@mcp.resource("config://settings/{key}")
async def get_setting(key: str, ctx: Context) -> str:
    '''Expose configuration as resources with context.'''
    settings = await load_settings()
    return json.dumps(settings.get(key, {}))
```

**When to use Resources vs Tools:**
- **Resources**: For data access with simple parameters (URI templates)
- **Tools**: For complex operations with validation and business logic

### Structured Output Types

FastMCP supports multiple return types beyond strings:

```python
from typing import TypedDict
from dataclasses import dataclass
from pydantic import BaseModel

# TypedDict for structured returns
class UserData(TypedDict):
    id: str
    name: str
    email: str

@mcp.tool()
async def get_user_typed(user_id: str) -> UserData:
    '''Returns structured data - FastMCP handles serialization.'''
    return {"id": user_id, "name": "John Doe", "email": "john@example.com"}

# Pydantic models for complex validation
class DetailedUser(BaseModel):
    id: str
    name: str
    email: str
    created_at: datetime
    metadata: Dict[str, Any]

@mcp.tool()
async def get_user_detailed(user_id: str) -> DetailedUser:
    '''Returns Pydantic model - automatically generates schema.'''
    user = await fetch_user(user_id)
    return DetailedUser(**user)
```

### Lifespan Management

Initialize resources that persist across requests:

```python
from contextlib import asynccontextmanager

@asynccontextmanager
async def app_lifespan():
    '''Manage resources that live for the server's lifetime.'''
    # Initialize connections, load config, etc.
    db = await connect_to_database()
    config = load_configuration()

    # Make available to all tools
    yield {"db": db, "config": config}

    # Cleanup on shutdown
    await db.close()

mcp = FastMCP("example_mcp", lifespan=app_lifespan)

@mcp.tool()
async def query_data(query: str, ctx: Context) -> str:
    '''Access lifespan resources through context.'''
    db = ctx.request_context.lifespan_state["db"]
    results = await db.query(query)
    return format_results(results)
```

### Transport Options

FastMCP supports two main transport mechanisms:

```python
# stdio transport (for local tools) - default
if __name__ == "__main__":
    mcp.run()

# Streamable HTTP transport (for remote servers)
if __name__ == "__main__":
    mcp.run(transport="streamable_http", port=8000)
```

**Transport selection:**
- **stdio**: Command-line tools, local integrations, subprocess execution
- **Streamable HTTP**: Web services, remote access, multiple clients

---

## Code Best Practices

### Code Composability and Reusability

Your implementation MUST prioritize composability and code reuse:

1. **Extract Common Functionality**:
   - Create reusable helper functions for operations used across multiple tools
   - Build shared API clients for HTTP requests instead of duplicating code
   - Centralize error handling logic in utility functions
   - Extract business logic into dedicated functions that can be composed
   - Extract shared markdown or JSON field selection & formatting functionality

2. **Avoid Duplication**:
   - NEVER copy-paste similar code between tools
   - If you find yourself writing similar logic twice, extract it into a function
   - Common operations like pagination, filtering, field selection, and formatting should be shared
   - Authentication/authorization logic should be centralized

### Python-Specific Best Practices

1. **Use Type Hints**: Always include type annotations for function parameters and return values
2. **Pydantic Models**: Define clear Pydantic models for all input validation
3. **Avoid Manual Validation**: Let Pydantic handle input validation with constraints
4. **Proper Imports**: Group imports (standard library, third-party, local)
5. **Error Handling**: Use specific exception types (httpx.HTTPStatusError, not generic Exception)
6. **Async Context Managers**: Use `async with` for resources that need cleanup
7. **Constants**: Define module-level constants in UPPER_CASE

## Quality Checklist

Before finalizing your Python MCP server implementation, ensure:

### Strategic Design
- [ ] Tools enable complete workflows, not just API endpoint wrappers
- [ ] Tool names reflect natural task subdivisions
- [ ] Response formats optimize for agent context efficiency
- [ ] Human-readable identifiers used where appropriate
- [ ] Error messages guide agents toward correct usage

### Implementation Quality
- [ ] FOCUSED IMPLEMENTATION: Most important and valuable tools implemented
- [ ] All tools have descriptive names and documentation
- [ ] Return types are consistent across similar operations
- [ ] Error handling is implemented for all external calls
- [ ] Server name follows format: `{service}_mcp`
- [ ] All network operations use async/await
- [ ] Common functionality is extracted into reusable functions
- [ ] Error messages are clear, actionable, and educational
- [ ] Outputs are properly validated and formatted

### Tool Configuration
- [ ] All tools implement 'name' and 'annotations' in the decorator
- [ ] Annotations correctly set (readOnlyHint, destructiveHint, idempotentHint, openWorldHint)
- [ ] All tools use Pydantic BaseModel for input validation with Field() definitions
- [ ] All Pydantic Fields have explicit types and descriptions with constraints
- [ ] All tools have comprehensive docstrings with explicit input/output types
- [ ] Docstrings include complete schema structure for dict/JSON returns
- [ ] Pydantic models handle input validation (no manual validation needed)

### Advanced Features (where applicable)
- [ ] Context injection used for logging, progress, or elicitation
- [ ] Resources registered for appropriate data endpoints
- [ ] Lifespan management implemented for persistent connections
- [ ] Structured output types used (TypedDict, Pydantic models)
- [ ] Appropriate transport configured (stdio or streamable HTTP)

### Code Quality
- [ ] File includes proper imports including Pydantic imports
- [ ] Pagination is properly implemented where applicable
- [ ] Filtering options are provided for potentially large result sets
- [ ] All async functions are properly defined with `async def`
- [ ] HTTP client usage follows async patterns with proper context managers
- [ ] Type hints are used throughout the code
- [ ] Constants are defined at module level in UPPER_CASE

### Testing
- [ ] Server runs successfully: `python your_server.py --help`
- [ ] All imports resolve correctly
- [ ] Sample tool calls work as expected
- [ ] Error scenarios handled gracefully